# assistant-ui × Claude Managed Agents

A Next.js chat app. assistant-ui renders everything; one Managed Agents session per conversation runs the analyst, and `lib/managed-agents/reducer.ts` folds each session's event log into the messages assistant-ui renders. The sidebar is the session list. There is no database. Needs Node 22+, `@anthropic-ai/sdk` 1.0 or later, and `@assistant-ui/react` 0.14.27 or later (the `defineToolkit`/`Tools` API and approvals on `useExternalStoreRuntime`).

## When the user asks to set this up, get it working, or debug it

1. **Invoke `/claude-api` first.** It is the source of truth for every SDK call in `app/api/` and every field in `agents/` and `environments/` (agents, environments, sessions, events, files, resources). Don't guess field names; the beta surface moves.
2. **Read `./skill.md`** and walk the user through its Setup checklist step by step, then use its Gotchas and debugging table when something is off. It's written for exactly this.
3. **After the base app works, offer extensions.** Ask which (if any) they want, then edit `agents/spreadsheet-analyst.md` and run a bare `ant apply --yes`, which publishes the edit as a new version the next session picks up:
   - **Multiagent red-team pass**: add a `multiagent: { type: "coordinator", agents: [...] }` roster so the analyst hands its numbers to a toolless reviewer. The handoff events (`session.thread_created`, `agent.thread_message_sent/received`) already arrive on the stream; the reducer currently ignores them, so this needs a rendering branch too.
   - **Memory store**: attach `resources: [{ type: "memory_store", ... }]` at session create so the analyst remembers per-dataset conventions across chats.
   - **MCP connector**: add an `mcp_servers` entry plus an `mcp_toolset`. MCP tools default to `always_ask`, so they light up the same approval gate for free.
   - **`ask_user` human tool**: a custom tool whose card renders buttons and answers `user.custom_tool_result` from the click (assistant-ui `addResult`), instead of auto-answering like `show_chart`.

   Pull exact shapes from the `/claude-api` skill's `shared/managed-agents-*.md` docs.

## Commands

- `npm run dev` — the app on http://localhost:3000 (binds localhost only)
- `ant apply --yes agents environments` — one-time provisioning of the agent + environment into `claude-lock.json` (ant 2.0 or later; `--yes` because you have no terminal for its prompt; it needs `ant auth login` or an exported `ANTHROPIC_API_KEY` and does not read `.env`)
- `npm run typecheck` — `tsc --noEmit`
- `npm run lint` — eslint (the copy-in `components/` are ignored on purpose)
- `npm test` — the reducer's golden-turn test; run it whenever the event mapping changes

## Conventions

- Name the Anthropic SDK client `client` (`const client = new Anthropic()`), in code and in docs.
- Never use the "CMA" acronym. Write "Managed Agents" or "Claude Managed Agents", and spell it out in identifiers and file names.
- Every route under `app/api/sessions/[id]/` must pass the id through `ownedSession()` (`lib/owned-session.ts`) before touching the API. File downloads additionally check the file belongs to that session. Don't add a session-less file route.
- Keep `lib/managed-agents/reducer.ts` pure: no fetch, no React, no clocks. That's what keeps it testable and keeps replay identical to live.
- `components/assistant-ui/`, `components/ui/`, `hooks/`, and `lib/utils.ts` are assistant-ui copy-in components (`npx assistant-ui add ...`). Regenerate them rather than hand-editing; put quickstart UI in `components/tool-uis/` and `app/`.
