# assistant-ui × Claude Managed Agents

A spreadsheet analyst in a chat window. [assistant-ui](https://www.assistant-ui.com/) is the whole frontend: the composer, the thread, the sidebar, the tool cards. One [Managed Agent](https://platform.claude.com/docs/en/managed-agents/overview) session per conversation is the whole backend: it holds the transcript, runs `bash` with pandas in a sandbox, and streams every step back as events. Drop in a CSV, ask a question, and approve each shell command inline before it runs.

```
sidebar ──▶ /api/sessions ─────────────────────────▶ /v1/sessions (list, create, archive)
        ──▶ /api/sessions/{id}/events ─────────────────▶ /v1/sessions/{id}/events (replay)

thread ──▶ /api/sessions/{id}/stream (SSE, opens first) ─▶ session event stream
       ──▶ /api/sessions/{id}/messages ───────────────▶ user.message
                                                            │
       reducer folds every event into            ┌────────┴─────────┐
       ThreadMessageLike[]:                       │ analyst (opus)   │
         agent.message ─▶ streamed text            │ bash · pandas    │
         agent.tool_use ─▶ terminal / search /     │ web_search       │
                            file / diff card       │ show_chart       │
         status_idle{requires_action} ─▶ ┐          └──────────────────┘
                                          Allow/Deny gate on the bash card
       ──▶ /api/sessions/{id}/confirm ──────────────▶ user.tool_confirmation
       ──▶ /api/sessions/{id}/files (upload) ───────▶ Files API + resources.add
```

The only credential is Anthropic auth. `npm run dev`, open `localhost:3000`, and drag `sample_data/sales.csv` into the chat.

## Why this pairing

An agent app has two halves that never get built at the same time. The chat UI wants a message array to render and callbacks to fire: assistant-ui gives you the primitives (composer, thread, tool cards, an approval gate) and asks you to bring the runtime. The agent wants a durable place to think, a sandbox to run code, and a loop that survives your tab closing: Managed Agents gives you the session and asks you to bring the surface. Each ships the half the other doesn't.

The join is one file. [`lib/managed-agents/reducer.ts`](lib/managed-agents/reducer.ts) is a pure function from a session's event log to assistant-ui's message model, and the same function runs over stored history and the live stream, so an old chat and a running one can never render differently. assistant-ui's `useExternalStoreRuntime` takes the folded array; its `useRemoteThreadListRuntime` takes the session list as the sidebar. There is no database anywhere in the app, because sessions already are one.

The event log carries more than text, and this is where assistant-ui earns its place. A `web_search` result is a structured list of sources, so it renders as source cards. An `edit` is an `old_string`/`new_string` pair, so it renders as a diff. And an `always_ask` tool call is a session that has *stopped and is waiting for a click*, which is exactly what assistant-ui's approval gate is for.

## Sessions are the thread list

Most chat apps grow a conversations table on day two. This one asks the Managed Agents API instead:

- **The sidebar** is a `RemoteThreadListAdapter` ([`session-list-adapter.ts`](lib/managed-agents/session-list-adapter.ts)) over `client.beta.sessions.list()`, filtered to sessions this quickstart created (a `metadata` tag). Thread id and session id are the same string.
- **New chat** calls `sessions.create()` from the adapter's `initialize()`, which assistant-ui invokes on the first message. The first message then retitles the session server-side, so the sidebar and the Anthropic Console show the same name.
- **Opening an old chat** replays `sessions.events.list()` through the reducer. Tool calls, approvals, denials, the chart: all rebuilt from the log, so nothing can be stale. Kill the server, restart, reload: every conversation comes back, because none of it ever lived here.
- **Archive and delete** are the sidebar's dropdown, mapped onto `sessions.archive()` and `sessions.delete()`.

Because a session id arrives from the browser and becomes an API path parameter, every route under `/api/sessions/[id]` first passes it through [`ownedSession()`](lib/owned-session.ts): the id must parse, resolve, belong to this quickstart's agent, carry our metadata tag, and not be archived. Files never exist outside a session either: uploads post to `/api/sessions/[id]/files` and downloads check the file id against that session's own file set before a byte moves. The server key can see the whole workspace; the gate is what keeps a guessed id from reading it.

## The approval gate

The agent's toolset sets `bash` to `permission_policy: always_ask` ([`agents/spreadsheet-analyst.md`](agents/spreadsheet-analyst.md)). When the analyst reaches for the shell, the session doesn't run the command. It emits the `agent.tool_use`, then parks:

```
session.status_idle { stop_reason: { type: "requires_action", event_ids: ["sevt_..."] } }
```

The reducer stamps `approval: { id }` onto that tool-call part and sets the message status to `requires-action`, which is all assistant-ui needs to render the gate. The terminal card shows the exact command with Allow and Deny under it; Deny takes an optional note. The click becomes:

```json
{ "type": "user.tool_confirmation", "tool_use_id": "sevt_...", "result": "deny",
  "deny_message": "Not on this box." }
```

The `tool_use_id` is the *event* id of the tool-use, and confirmations are batched into one send (two clicks in the same beat ride together, because racing sends can be rejected mid-resume). A denial reaches the agent as the tool's result, so it adjusts instead of retrying. Reload with the gate open and the buttons come back exactly where they were: the pending request is in the log, not in browser state.

Match the policy to the surface. `always_ask` belongs here because there is a human at a keyboard to answer it; a scheduled or headless deployment wants `always_allow` (or bash off), or the session parks forever waiting for a click that never comes.

## Token streaming and reasoning

The tail opens with `event_deltas: ["agent.message", "agent.thinking"]`. As the model writes, the session sends `event_start`, then `event_delta` text fragments, then the buffered `agent.message` that was always there; the reducer folds the fragments into the text part and reconciles when the buffered event lands (a preview is always a verbatim prefix of its final message). Previews are best-effort and never persisted, so an org without the streaming gate gets the same code path with replies arriving whole.

`agent.thinking` is a progress signal with no reasoning text in the current API, so it renders as an empty reasoning part: assistant-ui's chain-of-thought group shows "thinking" activity without the app inventing content. Don't promise streamed reasoning text; the API doesn't send it.

## Tool cards

Every tool the analyst can call has a card, registered as a render-only assistant-ui toolkit in [`components/tool-uis/`](components/tool-uis/) (no client `execute`, no build plugin):

| Tool | Card |
|---|---|
| `bash` | terminal: `$ command`, the approval gate, then stdout (error output in red) |
| `web_search` | the query as a chip, `search_result` blocks as source cards |
| `web_fetch` | the URL, then a preview of what came back |
| `read` / `write` / `glob` / `grep` | path or pattern, with collapsible output |
| `edit` | `old_string` → `new_string` as a unified diff (assistant-ui's `DiffViewer`) |
| `show_chart` | a custom, client-executed tool: an inline SVG chart |
| anything else | `ToolFallback` (MCP tools, other custom tools) |

`show_chart` is the one *custom* tool. Managed Agents doesn't run it: the session parks on it, the card draws the chart from the tool's input, and the session controller answers with a `user.custom_tool_result` ("Rendered to the user in the chat.") so the agent continues. Custom tools take a *result*, never a confirmation; sending `user.tool_confirmation` for one is a 400.

## Attachments become session files

Dropping a CSV on the composer runs the attachment adapter ([`attachments.ts`](lib/managed-agents/attachments.ts)): it awaits `initialize()` so a session exists, uploads to the Files API, and mounts the file read-only into the sandbox (`sessions.resources.add`, landing under `/mnt/session/uploads/`), all before the message is sent. The message just tells the analyst where the file is, and the mounted file shows as a chip on the thread.

Deliverables the analyst writes to `/mnt/session/outputs/` are meant to come back through `files.list({ scope_id })` as download chips. That query parameter is newer than the rest of the API and is not enabled on every organization yet; where it isn't, the call returns `400 unknown field scope_id`, [`session-files.ts`](lib/managed-agents/session-files.ts) catches it, and you get the upload chips without the download chips. The route and the membership check are written to the documented shape, so the chips light up the day the parameter reaches your org.

## Quickstart

```bash
cd managed-agents/assistant-ui
npm install
claude
```

Then ask: **"walk me through setting this up."** Claude reads [`skill.md`](./skill.md) and drives the whole thing. Or by hand:

```bash
ant auth login                  # or export ANTHROPIC_API_KEY (and put it in .env for the app)
ant apply agents environments   # one-time: one agent + one environment, IDs recorded in claude-lock.json
npm run dev                     # open http://localhost:3000, drop in sample_data/sales.csv
```

[`ant apply`](https://platform.claude.com/docs/en/cli-sdks-libraries/cli/apply) (the [`ant` CLI](https://platform.claude.com/docs/en/cli-sdks-libraries/cli/quickstart) 2.0 or later, `brew install anthropics/tap/ant`) reads the agent from [`agents/spreadsheet-analyst.md`](agents/spreadsheet-analyst.md), whose frontmatter holds the model and tools and whose prose is the system prompt, and the sandbox from [`environments/spreadsheet-analyst.yaml`](environments/spreadsheet-analyst.yaml). It shows the plan, creates both once you approve, and records their IDs in `claude-lock.json`, which the app reads. To change the agent, edit its file and run a bare `ant apply`: that publishes a new version of the same agent, and the next session uses it. This repository ignores `claude-lock.json`, since every reader creates their own resources. In a project of your own, commit it.

Try: *"Summarize this file, then chart revenue by month."* You'll see a file card, a search or two if you ask it to cross-check, an Allow/Deny gate on every `bash` command, and a chart card.

Token previews (`event_deltas`) are part of the 2026-07-01 Managed Agents update and are gated per organization. Without the streaming gate everything still works and replies arrive whole instead of streaming.

## Files

| | |
|---|---|
| `agents/spreadsheet-analyst.md` | The agent for `ant apply`: model, tools (bash `always_ask`, the `show_chart` custom tool), system prompt |
| `environments/spreadsheet-analyst.yaml` | Its sandbox: cloud, open networking, pandas preinstalled |
| `lib/managed-agents/reducer.ts` | The bridge: event log → messages (pure, unit-tested) |
| `lib/managed-agents/session-controller.ts` | Per-session replay + live tail + send/confirm/interrupt, batched approvals |
| `lib/managed-agents/session-list-adapter.ts` | The sidebar's `RemoteThreadListAdapter` over the session list |
| `lib/managed-agents/runtime-provider.tsx` | `useRemoteThreadListRuntime` + per-session `useExternalStoreRuntime` |
| `lib/managed-agents/attachments.ts` | Composer attachments → Files API upload + sandbox mount |
| `lib/owned-session.ts` | The session ownership gate every route goes through |
| `app/api/sessions/**` | Route handlers: list/create/replay/tail/messages/confirm/files/interrupt |
| `components/tool-uis/` | The tool cards and the approval bar |
| `components/assistant-ui/`, `components/ui/` | assistant-ui copy-in components (see `components/NOTICE.md`) |
| `app/assistant.tsx` | Sidebar + thread + toolkit + suggestions, composed |
| `skill.md` | Setup walkthrough, gotchas, debugging |

Runtime is Node 22 with Next.js 16 (App Router). `@anthropic-ai/sdk` needs 0.109.0 or later: that release is the first with `event_deltas` and the session event helpers. `@assistant-ui/react` 0.14.27 is the first line with the `defineToolkit` / `Tools` API and the approval gate on `useExternalStoreRuntime`; the copy-in components under `components/` were generated against it (`npx assistant-ui add ...`) and are MIT-licensed by AgentbaseAI Inc.
