# Third-party components

`components/assistant-ui/`, `components/ui/`, `components/icons/`, `hooks/`, and
`lib/utils.ts` are the assistant-ui copy-in components, added the way any
assistant-ui app adds them (`npx assistant-ui@latest add thread thread-list ...`).
Regenerate or extend them with that command rather than treating them as this
quickstart's source.

They are distributed under the MIT license:

```
MIT License

Copyright (c) 2025 AgentbaseAI Inc.

Permission is hereby granted, free of charge, to any person obtaining a copy
of this software and associated documentation files (the "Software"), to deal
in the Software without restriction, including without limitation the rights
to use, copy, modify, merge, publish, distribute, sublicense, and/or sell
copies of the Software, and to permit persons to whom the Software is
furnished to do so, subject to the following conditions:

The above copyright notice and this permission notice shall be included in all
copies or substantial portions of the Software.

THE SOFTWARE IS PROVIDED "AS IS", WITHOUT WARRANTY OF ANY KIND, EXPRESS OR
IMPLIED, INCLUDING BUT NOT LIMITED TO THE WARRANTIES OF MERCHANTABILITY,
FITNESS FOR A PARTICULAR PURPOSE AND NONINFRINGEMENT. IN NO EVENT SHALL THE
AUTHORS OR COPYRIGHT HOLDERS BE LIABLE FOR ANY CLAIM, DAMAGES OR OTHER
LIABILITY, WHETHER IN AN ACTION OF CONTRACT, TORT OR OTHERWISE, ARISING FROM,
OUT OF OR IN CONNECTION WITH THE SOFTWARE OR THE USE OR OTHER DEALINGS IN THE
SOFTWARE.
```

The quickstart's own code (`app/`, `lib/`, `setup/`, `components/tool-uis/`)
follows the license at the repository root.
